# mcp-tunnels

Connect Claude to an MCP server running inside your private network through an
Anthropic MCP tunnel — no inbound ports, no public exposure, no IP allowlisting
on your origin. Traffic flows over an outbound-only connection. For more
details, see the docs for
[MCP tunnels](https://platform.claude.com/docs/en/agents-and-tools/mcp-tunnels/overview).

## Commands

### `/create-docker-mcp-tunnel [deployment-dir]`

Drives the MCP tunnels
[**quickstart**](https://platform.claude.com/docs/en/agents-and-tools/mcp-tunnels/quickstart)
end to end on your machine, using Docker
Compose with manually supplied credentials (the shortest path for local
testing). It walks you through the parts only you can do in the Claude Console
and runs everything else for you:

1. **Preflight** — checks Docker, Docker Compose, OpenSSL, and outbound
   connectivity.
2. **Create the tunnel** (Console) — you create it and copy the domain; the
   token stays out of the chat and goes into a locked-down, gitignored `.env`.
3. **Certificates** — generates a CA and a server certificate with OpenSSL,
   with the exact extensions the tunnel requires.
4. **Register the CA** (Console) — you upload `ca.crt`; the tunnel goes Active.
5. **Upstream** — scaffolds a verifiable FastMCP sample server, or wires up an
   MCP server you already have.
6. **Proxy config + Compose** — writes `mcp-proxy.yaml` and a
   `docker-compose.yaml` with digest-pinned images and the cloudflared agent.
7. **Start and verify** — brings the stack up and checks the proxy and tunnel
   logs.
8. **Call it from Claude** — shows you how to reach the server from Managed
   Agents and the Messages API.

It also carries a troubleshooting matrix (TLS handshake failures, the
`routes`-must-be-a-map gotcha, the `tls.key` permission issue, the
config-is-not-hot-reloaded trap, upstream IP validation) and the operational
basics for token rotation and certificate renewal.

**Usage:**

```
/create-docker-mcp-tunnel
/create-docker-mcp-tunnel ~/work/my-tunnel
```

### Copying the CA certificate to another machine

You register the CA in the Console from a browser, which is often a different
machine than the one running the stack (for example, the tunnel runs in a
remote homespace but you upload `ca.crt` from your laptop or devbox). Only the
**certificate** (`<deployment-dir>/data/ca.crt`, ~1 KB PEM) leaves the host —
never `data/ca.key` or `data/tls.key`.

For a file this small, the simplest path is to print it and paste it into the
Console's certificate field directly:

```bash
cat <deployment-dir>/data/ca.crt   # default: ~/mcp-tunnel/data/ca.crt
```

To copy it as a file with `scp`, run the command from whichever machine can
SSH to the other (`scp` can't relay between two remotes). Pulling from a
homespace onto your devbox — if you've run `coder config-ssh`, the host is
`coder.<workspace>`:

```bash
scp coder.<workspace>:<deployment-dir>/data/ca.crt .
# generic form: scp <homespace-ssh-host>:~/mcp-tunnel/data/ca.crt .
```

Or push from the host to the devbox, if the host can reach it:

```bash
scp <deployment-dir>/data/ca.crt <user>@<devbox-host>:~/
```

## What gets built

A small container stack on your host:

| Container | Role |
|---|---|
| **mcp-proxy** | Anthropic's proxy. Terminates inner TLS with a cert you control, validates upstream IPs, routes by hostname. |
| **cloudflared** | The tunnel agent. Outbound-only to the Anthropic tunnel edge; shares the proxy's network namespace. |
| **hello-mcp** *(optional)* | A FastMCP sample server, only if you don't have an MCP server to expose yet. |

When it's running, the routed server is reachable from Claude at
`https://<subdomain>.<your-tunnel-domain>/<path>` with nothing listening on a
public port.

## Requirements

- Docker and Docker Compose.
- OpenSSL 1.1.1 or newer.
- A Claude Console role that can manage MCP tunnels.
- Outbound access to `api.anthropic.com:443` and the tunnel edge on 7844
  TCP/UDP. No inbound ports are opened.

## Scope and next steps

This plugin targets the **manual-credentials, single-host, local-testing**
path. For a hardened single-host deployment (non-root, read-only rootfs,
dropped capabilities), a Kubernetes deployment, or programmatic access via
[Workload Identity Federation](https://platform.claude.com/docs/en/manage-claude/workload-identity-federation),
see the official deployment guides:
[Deploy with Docker Compose](https://platform.claude.com/docs/en/agents-and-tools/mcp-tunnels/deploy-compose) /
[Deploy with Helm](https://platform.claude.com/docs/en/agents-and-tools/mcp-tunnels/deploy-helm).

## Author

Anthropic (support@anthropic.com)

## License

See `LICENSE`.
