---
description: Stand up an Anthropic MCP tunnel locally with Docker Compose so Claude can call a private MCP server (manual-credentials quickstart).
argument-hint: "[deployment-dir] (default: ./mcp-tunnel)"
allowed-tools: [Bash, Read, Write, Edit, AskUserQuestion]
---

# Create a Docker MCP tunnel

Drive the
[**MCP tunnels quickstart**](https://platform.claude.com/docs/en/agents-and-tools/mcp-tunnels/quickstart)
end to end: from zero to Claude calling a private MCP server through an
Anthropic-operated tunnel, using Docker Compose with manually supplied
credentials (the shortest path for local testing).

You are guiding the user through a mix of **local commands you run** and
**Console actions only they can do** (creating the tunnel, uploading the CA).
Be a careful operator: explain each step briefly, run the commands, check the
output, and stop with a clear diagnosis if something fails.

Deployment directory: use `$ARGUMENTS` if the user passed a path, otherwise
default to `./mcp-tunnel`. Refer to it below as `$DIR`.

## What you'll build

A container stack on the user's machine:

- **mcp-proxy** — Anthropic's proxy. Terminates the inner TLS handshake using
  a certificate the user controls, validates upstream IPs, routes by hostname.
- **cloudflared** — the tunnel agent. Outbound-only connection to the Anthropic
  tunnel edge; shares the proxy's network namespace.
- **hello-mcp** *(optional)* — a sample FastMCP server, only if the user has no
  MCP server of their own to expose yet.

When it's up, the routed server is reachable from Claude at
`https://<subdomain>.<tunnel-domain>/<path>` with nothing listening on a public
port.

## Step 0 — Preflight

Run these and report what's missing before going further:

```bash
docker --version && docker compose version && openssl version
```

- Docker + Docker Compose are required. `openssl` 1.1.1+ is required (the
  commands below use `-addext`, available in 1.1.1+).
- Confirm the host has **outbound** access to `api.anthropic.com:443` and the
  tunnel edge (`198.41.192.0/19`, `2606:4700:a0::/44`) on **7844 TCP and UDP**.
  No inbound ports are opened.

If `docker compose` (v2) is unavailable but `docker-compose` (v1) exists, use
that and tell the user; the compose file is v2-compatible.

## Step 1 — Create the tunnel (Console — user action)

Tell the user to do this in the [Claude Console](https://console.anthropic.com)
(see [Create a tunnel](https://platform.claude.com/docs/en/agents-and-tools/mcp-tunnels/console#create-a-tunnel)):

1. Sidebar → **Manage → MCP tunnels** → **New tunnel**. Give it a name.
2. Leave **Set up programmatic access** **off** — this quickstart uses manual
   credentials.
3. Open the tunnel. From the **Connection** section copy two values:
   - **Domain** — looks like `abcd1234.tunnel.anthropic.com`
   - **Token** — click the eye icon, then copy

Then ask the user, via AskUserQuestion or a direct prompt, for the **Domain**.
**Do not ask them to paste the Token into the chat.** The token is a secret
that authenticates the outbound tunnel connection; keep it out of the
transcript. Instead, tell them you will create a `$DIR/.env` file and they
should paste the token into it themselves (Step 3), or have them export it:
`export TUNNEL_TOKEN='eyJ...'` in the shell you'll run compose from.

Record the domain as `TUNNEL_DOMAIN` for the steps below.

## Step 2 — Deployment directory

```bash
mkdir -p "$DIR"/{config,data}
cd "$DIR"
```

## Step 3 — Credentials file

Create `$DIR/.env` (compose auto-loads it; this survives reboots, unlike a
shell `export`). Write `TUNNEL_DOMAIN` yourself; leave a placeholder for the
secret and have the **user** fill it in:

```
TUNNEL_DOMAIN=<the domain from step 1>
TUNNEL_TOKEN=PASTE_TUNNEL_TOKEN_HERE
```

Then lock it down and make sure it never gets committed:

```bash
chmod 600 "$DIR/.env"
printf '.env\ndata/\n' > "$DIR/.gitignore"
```

Pause and have the user replace `PASTE_TUNNEL_TOKEN_HERE` with the real token
(tell them the exact file path). Verify it's set without printing it:

```bash
cd "$DIR" && grep -q '^TUNNEL_TOKEN=eyJ' .env && echo "token looks set" || echo "token NOT set — edit .env"
```

Load it for the openssl/config steps in this shell:

```bash
cd "$DIR" && set -a && . ./.env && set +a && echo "domain: $TUNNEL_DOMAIN"
```

## Step 4 — Generate the CA and server certificate

The proxy terminates an inner TLS handshake using a certificate signed by a CA
the user controls. Generate both (Linux/macOS shown; the
[quickstart](https://platform.claude.com/docs/en/agents-and-tools/mcp-tunnels/quickstart)
also has a Windows PowerShell variant — offer it if the user is on Windows):

```bash
cd "$DIR"

openssl req -x509 -newkey rsa:2048 -nodes \
  -keyout data/ca.key -out data/ca.crt \
  -days 3650 -subj "/CN=mcp-tunnel-ca" \
  -addext "basicConstraints=critical,CA:TRUE" \
  -addext "keyUsage=critical,keyCertSign,cRLSign" \
  -addext "subjectKeyIdentifier=hash"

cat > data/tls.ext <<EOF
subjectAltName = DNS:${TUNNEL_DOMAIN},DNS:*.${TUNNEL_DOMAIN}
authorityKeyIdentifier = keyid,issuer
extendedKeyUsage = serverAuth
EOF

openssl req -newkey rsa:2048 -nodes \
  -keyout data/tls.key -out /tmp/server.csr \
  -subj "/CN=${TUNNEL_DOMAIN}"
openssl x509 -req -in /tmp/server.csr \
  -CA data/ca.crt -CAkey data/ca.key -CAcreateserial \
  -out data/tls.crt -days 90 -extfile data/tls.ext

chmod 644 data/tls.key
```

Why these flags: the explicit `-addext` extensions make the CA satisfy the
tunnel's [certificate requirements](https://platform.claude.com/docs/en/agents-and-tools/mcp-tunnels/reference#certificate-requirements)
regardless of distro `openssl.cnf` defaults;
`-extfile` (not `-copy_extensions`, which is OpenSSL 3.0+ only) keeps this
working on OpenSSL 1.1.x and adds the `AuthorityKeyIdentifier` the proxy
requires. `chmod 644 data/tls.key` is **required**: openssl writes the key
`0600` but the proxy container runs as a non-root user and must read it.

`data/tls.key` and `data/ca.key` are sensitive — they live under `data/`,
which the `.gitignore` from Step 3 already excludes.

## Step 5 — Register the CA (Console — user action)

Have the user, on the tunnel detail page, scroll to **Certificates** →
**Add certificate**
(see [Add a CA certificate](https://platform.claude.com/docs/en/agents-and-tools/mcp-tunnels/console#add-a-ca-certificate)),
and upload `$DIR/data/ca.crt` (or paste its contents —
print it with `cat data/ca.crt` so they can copy it). The tunnel status flips
to **Active** once a certificate is registered. The tunnel will not appear in
the agent picker until this is done.

Wait for the user to confirm the tunnel shows **Active** before continuing.

## Step 6 — Choose the upstream MCP server

Ask the user (AskUserQuestion):

- **"I have an MCP server already"** — get its reachable address as
  `scheme://host:port` (port mandatory, no path — the proxy rejects a path in
  the upstream value at config load). It must be reachable from the proxy
  container and resolve to an RFC1918 private address (`10/8`, `172.16/12`,
  `192.168/16`); the proxy refuses public/loopback upstreams by default
  (SSRF protection). If it runs as a Compose service, add it to the compose
  file so it shares the network. If it runs on the host, see Troubleshooting
  ("host process"). Pick a route subdomain with the user (e.g. `wiki`).
- **"Use the sample server"** — scaffold the FastMCP `hello-server` below as a
  Compose service `hello-mcp` and route subdomain `echo`.

### Sample server (only if chosen)

Write `$DIR/hello_server.py`:

```python
from mcp.server.fastmcp import FastMCP

mcp = FastMCP("hello-server", host="0.0.0.0", port=9000)


@mcp.tool()
def hello(name: str = "world") -> str:
    """Say hello to someone."""
    return f"Hello, {name}!"


if __name__ == "__main__":
    mcp.run(transport="streamable-http")
```

## Step 7 — Proxy config

Write `$DIR/config/mcp-proxy.yaml`. `tunnel_domain` is **required** (the
proxy strips it from the incoming hostname to find the subdomain in `routes`).
`routes` is a **flat map** subdomain → upstream URL, *not* a list:

```yaml
listen_addr: ":8080"
log_level: info
tunnel_domain: <TUNNEL_DOMAIN>
tls:
  cert_file: /data/tls.crt
  key_file: /data/tls.key
routes:
  echo: http://hello-mcp:9000
```

Substitute the real `TUNNEL_DOMAIN`. Replace the `routes:` block with the
user's chosen subdomain → upstream if they brought their own server (e.g.
`wiki: http://wiki-mcp.internal:8080`). You can keep multiple routes.

## Step 8 — Compose file

Write `$DIR/docker-compose.yaml`. Images are pinned by digest:

```yaml
services:
  mcp-proxy:
    image: us-docker.pkg.dev/anthropic-public-registry/images/mcp-proxy@sha256:6b9adedbf2763143ec72f106ecaf0ce7fd3294e89b208f54a1db97a33d14c5ba
    command: ["-config", "/etc/mcp-proxy/config.yaml"]
    volumes:
      - ./config/mcp-proxy.yaml:/etc/mcp-proxy/config.yaml:ro
      - ./data:/data:ro
    restart: unless-stopped

  cloudflared:
    image: cloudflare/cloudflared@sha256:6b599ca3e974349ead3286d178da61d291961182ec3fe9c505e1dd02c8ac31b0
    command: tunnel --no-autoupdate run --url http://localhost:8080
    environment:
      - TUNNEL_TOKEN
    network_mode: "service:mcp-proxy"
    restart: unless-stopped
```

`--url http://localhost:8080` is **required** in the manual flow: no ingress
rules are pushed server-side, so without it cloudflared 503s every request.
`network_mode: "service:mcp-proxy"` shares the proxy's netns so
`localhost:8080` reaches it. `environment: - TUNNEL_TOKEN` (no value) passes
the variable through from `.env`.

If the sample server was chosen, append the service:

```yaml
  hello-mcp:
    image: python:3.13-slim
    working_dir: /app
    volumes:
      - ./hello_server.py:/app/hello_server.py:ro
    command: sh -c "pip install --quiet mcp && python hello_server.py"
    restart: unless-stopped
```

If the user brought their own server *and* it's containerized, add its service
here too so it shares the Compose network with the proxy.

(For a hardened single-host deployment — non-root user, read-only rootfs,
`cap_drop: ALL`, `no-new-privileges` — point the user at
[Deploy with Docker Compose](https://platform.claude.com/docs/en/agents-and-tools/mcp-tunnels/deploy-compose);
this quickstart keeps it minimal for fast local testing.)

## Step 9 — Start and verify

```bash
cd "$DIR" && docker compose up -d
sleep 5
docker compose logs mcp-proxy | grep -i "route configured"
docker compose logs cloudflared | grep -i "Registered tunnel connection"
```

Expect one `route configured` line per route and **four**
`Registered tunnel connection` lines. Containers take a few seconds; rerun the
log greps if they come back empty (don't conclude failure on the first empty
result). If they stay empty, go to Troubleshooting.

## Step 10 — Call it from Claude

Tell the user both options:

**Managed Agents (Console):** **Managed Agents → Sessions** → new session →
agent picker **Create new agent** → **+ MCP Server** → select the tunnel →
**Subdomain** = the route (`echo`), **Path** = `mcp` (FastMCP
`streamable-http` serves at `/mcp`). Then ask: *"Use the hello tool to greet
tunnel."* — expect a tool call and its result.

**Messages API:** the host is `<subdomain>.<tunnel-domain>`; the path is
whatever the upstream serves (`/mcp` for FastMCP). Use an API key for the
workspace the tunnel was created in.

```bash
curl https://api.anthropic.com/v1/messages \
  -H "Content-Type: application/json" \
  -H "x-api-key: $ANTHROPIC_API_KEY" \
  -H "anthropic-version: 2023-06-01" \
  -H "anthropic-beta: mcp-client-2025-11-20" \
  -d "{
    \"model\": \"claude-opus-4-7\",
    \"max_tokens\": 1024,
    \"mcp_servers\": [{\"type\": \"url\", \"name\": \"echo\", \"url\": \"https://echo.${TUNNEL_DOMAIN}/mcp\"}],
    \"tools\": [{\"type\": \"mcp_toolset\", \"mcp_server_name\": \"echo\"}],
    \"messages\": [{\"role\": \"user\", \"content\": \"call hello with name=tunnel\"}]
  }"
```

The tunnel carries encrypted traffic but does **not** authenticate to the
upstream. If the upstream MCP server requires its own auth, the user supplies
it the same as for any other MCP server.

## Troubleshooting (diagnose in this order)

| Symptom | Cause | Fix |
|---|---|---|
| Caller sees HTTP 500; cloudflared logs `No ingress rules were defined` | cloudflared has no local target | Ensure `--url http://localhost:8080` and `network_mode: "service:mcp-proxy"` are both present, then `docker compose up -d` |
| Proxy exits `cannot unmarshal !!seq into map[string]string` | `routes` written as a YAML list | Use `routes: { name: http://host:port }`, not a list of objects |
| Proxy exits `open /data/tls.key: permission denied` | key is `0600`, proxy runs non-root | `chmod 644 data/tls.key` |
| Proxy logs `no route for host` (caller gets `502 No route configured for host`) | `tunnel_domain` missing or wrong | Set it to the exact domain on the tunnel detail page; then **restart the proxy** (next row) |
| Edited config but nothing changed | proxy does **not** hot-reload `config.yaml` (only `tls.cert_file`) | `docker compose restart mcp-proxy` — `up -d` alone won't recreate it on a file-content change |
| `tls handshake failed ... unknown certificate authority` | CA not registered/revoked on this tunnel | Re-upload `data/ca.crt` in the Console (Step 5) |
| `tls handshake failed ... bad certificate` | server cert SAN ≠ `*.<tunnel-domain>`, or expired | Regenerate the server cert (Step 4) with the correct `TUNNEL_DOMAIN` |
| `IP validation failed: <ip> is not a private address` | upstream resolves outside RFC1918 (e.g. `127.0.0.1`, public IP) | Run the upstream as a Compose service on the proxy's network; or narrow `upstream.allowed_ips` deliberately (avoid `0.0.0.0/0` outside local testing) |
| `dial tcp ...: connect: connection refused` for `host.docker.internal` | rootless Docker can't reach the host netns | Run the MCP server as a Compose service instead of a host process |
| HTTP 502, no `request started` in proxy log | cloudflared hadn't finished registering, or rolling update | Wait for ×4 `Registered tunnel connection` and retry |
| Tunnel missing from agent **+ MCP Server** picker | no active certificate, or wrong workspace | Register a CA cert (Step 5); open the session in the tunnel's workspace |
| `curl https://<proxy>:8080` fails `wrong version number` | expected — listener is plaintext WS, TLS is inside the WS stream | Don't curl the proxy directly; verify via Managed Agent or Messages API |

`docker compose logs cloudflared` (token/edge reachability) and
`docker compose logs mcp-proxy` (config/cert/routing) are the two primary
diagnostics. Check the outbound connection first, then the inner TLS handshake,
then upstream routing. See
[Troubleshooting](https://platform.claude.com/docs/en/agents-and-tools/mcp-tunnels/troubleshooting)
for additional cases.

## Operational notes (mention briefly, don't run unprompted)

- **Token rotation:** Console → **Rotate token** invalidates the old token
  immediately. Update `TUNNEL_TOKEN` in `.env` and
  `docker compose up -d cloudflared`.
- **Cert renewal:** the server cert is valid 90 days. Re-sign with the same CA
  (the registered CA doesn't change) and replace `data/tls.crt`; the proxy
  polls and reloads it, no restart needed.
- **Config changes always need** `docker compose restart mcp-proxy`.

## Wrap up

Summarize: deployment dir, route(s) configured, tunnel domain, and the exact
URL Claude reaches the server at. Remind the user the token is a live secret in
`$DIR/.env` (chmod 600, gitignored) and that this is a local-testing setup —
point them at
[Deploy with Docker Compose](https://platform.claude.com/docs/en/agents-and-tools/mcp-tunnels/deploy-compose) /
[Deploy with Helm](https://platform.claude.com/docs/en/agents-and-tools/mcp-tunnels/deploy-helm)
for a hardened or programmatic-access deployment.
